---
title: Claude Opus 5
url: https://platform.claude.com/docs/en/models/opus-5/overview
description: "Claude Opus 5 reference: lifecycle status, model IDs on every platform, context window, output limits, pricing, and migration resources. Claude Opus 5 is a legacy model; Claude Opus 5.6 is the current Opus model."
---

**Legacy.** Released July 24, 2026.

Although Claude Opus 5 is still available, you should consider migrating to Claude Opus 5.6. [See Claude Opus 5.6](https://platform.claude.com/docs/en/models/opus-5-6/overview) · [Migrate to Claude Opus 5.6](https://platform.claude.com/docs/en/models/opus-5-6/migration-guide#migrating-from-claude-opus-5)

Model ID: `claude-opus-5`

Context window: 1M tokens · Max output: 128K tokens · Input pricing: $5 / MTok · Output pricing: $25 / MTok

[Announcement](https://www.anthropic.com/news/claude-opus-5)

## How it compares to the current lineup

| Model | Context | Max output | Price / MTok | Thinking | Default effort | Knowledge cutoff |
| :---- | :---- | :---- | :---- | :---- | :---- | :---- |
| [Claude Fable 5.2](https://platform.claude.com/docs/en/models/fable-5-2/overview) | 1M | 128K | $8 / $40 | Adaptive (always on) | `high` | Jun 2026 |
| [Claude Opus 5.6](https://platform.claude.com/docs/en/models/opus-5-6/overview) | 1M | 128K | $4 / $20 | Adaptive (always on) | `medium` | Oct 2026 |
| **Claude Opus 5** (this model) | 1M | 128K | $5 / $25 | Adaptive | `high` | May 2026 |
| [Claude Sonnet 5.6](https://platform.claude.com/docs/en/models/sonnet-5-6/overview) | 1M | 128K | $2 / $10 | Adaptive (always on) | `medium` | Oct 2026 |
| [Claude Haiku 5.5](https://platform.claude.com/docs/en/models/haiku-5-5/overview) | 1M | 128K | From $0.10 / $0.50 | Adaptive | `medium` | Jun 2026 |

* **Context:** 1M tokens is roughly 555k words or 2.5M Unicode characters on the current tokenizer (introduced with Claude Opus 4.7); models before it fit about 750k words in 1M tokens. 200k tokens is roughly 150k words.
* **Max output:** Synchronous Messages API limit. On the Message Batches API, Claude Opus 5.5, Claude Opus 5, Claude Sonnet 5.5, Claude Sonnet 5, Claude Haiku 5.5, Claude Opus 4.8, Claude Opus 4.7, Claude Opus 4.6, and Claude Sonnet 4.6 support up to 300k output tokens with the output-300k-2026-03-24 beta header.
* **Price / MTok:** Input / output, base price per million tokens. Batch API requests are 50% off; prompt caching reads cost 10% of the base input price (2.5% on Claude Fable 5.2, Claude Mythos 5.2, Claude Fable 5.1, and Claude Mythos 5.1, 5% on Claude Opus 5.6, Claude Opus 5.5, Claude Sonnet 5.6, and Claude Sonnet 5.5). See Pricing for the full list.
* **Thinking:** Adaptive thinking lets the model decide how much to think, steered by effort. Extended thinking is the manual budget\_tokens mode on earlier models.
* **Default effort:** The effort parameter’s default on the Claude API. Models without a value don’t support the parameter.
* **Knowledge cutoff:** Reliable knowledge cutoff: the date through which the model’s knowledge is most extensive and reliable.

## Specifications

### Model IDs

| Platform | Model ID |
| :---- | :---- |
| Claude API | `claude-opus-5` |
| [Amazon Bedrock](https://platform.claude.com/docs/en/build-with-claude/claude-in-amazon-bedrock) | `anthropic.claude-opus-5` |
| [Amazon Bedrock (bedrock-runtime)](https://platform.claude.com/docs/en/build-with-claude/claude-on-amazon-bedrock-legacy) | `global.anthropic.claude-opus-5` |
| [Claude Models on Google Cloud (Google managed)](https://platform.claude.com/docs/en/build-with-claude/claude-models-on-google-cloud/google-managed) | `claude-opus-5` |
| [Microsoft Foundry](https://platform.claude.com/docs/en/build-with-claude/claude-in-microsoft-foundry) | `claude-opus-5` |
| [Claude Platform on AWS](https://platform.claude.com/docs/en/build-with-claude/claude-platform-on-aws) | `claude-opus-5` |
| [Claude Models on Google Cloud (Anthropic managed)](https://platform.claude.com/docs/en/build-with-claude/claude-models-on-google-cloud/anthropic-managed) | `claude-opus-5` |

### Pricing

| Feature | Value |
| :---- | :---- |
| Input | $5 / MTok |
| Output | $25 / MTok |
| [5m cache write](https://platform.claude.com/docs/en/build-with-claude/prompt-caching) | $6.25 / MTok |
| [1h cache write](https://platform.claude.com/docs/en/build-with-claude/prompt-caching) | $10 / MTok |
| [Cache read](https://platform.claude.com/docs/en/build-with-claude/prompt-caching) | $0.50 / MTok |
| [Batch API](https://platform.claude.com/docs/en/build-with-claude/batch-processing) | 50% discount on input and output |

[Full price list](https://platform.claude.com/docs/en/about-claude/pricing)

### Capabilities

| Feature | Value |
| :---- | :---- |
| [Context window](https://platform.claude.com/docs/en/build-with-claude/context-windows) | 1M tokens |
| Max output | 128K tokens |
| [Max output (Batch API, beta)](https://platform.claude.com/docs/en/build-with-claude/batch-processing#extended-output-beta) | 300K tokens |
| [Thinking](https://platform.claude.com/docs/en/build-with-claude/thinking) | Adaptive |
| [Default effort](https://platform.claude.com/docs/en/build-with-claude/effort) | `high` |
| Input → output | Text and images → text |
| Reliable knowledge cutoff | May 2026 |
| Training data cutoff | May 2026 |

### Availability

| Feature | Value |
| :---- | :---- |
| [Status](https://platform.claude.com/docs/en/about-claude/model-deprecations) | Active (legacy) |
| Released | July 24, 2026 |
| Retirement | Not sooner than July 24, 2027 |
| Platforms | Claude API, [Amazon Bedrock](https://platform.claude.com/docs/en/build-with-claude/claude-in-amazon-bedrock), [Amazon Bedrock (bedrock-runtime)](https://platform.claude.com/docs/en/build-with-claude/claude-on-amazon-bedrock-legacy), [Claude Models on Google Cloud (Google managed)](https://platform.claude.com/docs/en/build-with-claude/claude-models-on-google-cloud/google-managed), [Microsoft Foundry](https://platform.claude.com/docs/en/build-with-claude/claude-in-microsoft-foundry), [Claude Platform on AWS](https://platform.claude.com/docs/en/build-with-claude/claude-platform-on-aws), [Claude Models on Google Cloud (Anthropic managed)](https://platform.claude.com/docs/en/build-with-claude/claude-models-on-google-cloud/anthropic-managed) |

## Good to know

* On the [Message Batches API](https://platform.claude.com/docs/en/build-with-claude/batch-processing#extended-output-beta), Claude Opus 5 supports up to 300k output tokens with the `output-300k-2026-03-24` beta header.
* The minimum cacheable prompt length is 512 tokens. See [Prompt caching](https://platform.claude.com/docs/en/build-with-claude/prompt-caching#cache-limitations).
* Query limits and capabilities programmatically with the [Models API](https://platform.claude.com/docs/en/api/models/list).

## Resources

<CardGroup cols={3}>
  <Card title="Migrate to Claude Opus 5.6" icon="arrows-left-right" href="https://platform.claude.com/docs/en/models/opus-5-6/migration-guide#migrating-from-claude-opus-5">
    What changes when moving from Claude Opus 5 to Claude Opus 5.6.
  </Card>

  <Card title="Claude Opus 5.6" icon="arrow-right" href="https://platform.claude.com/docs/en/models/opus-5-6/overview">
    The current Opus model: overview, specs, and resources.
  </Card>

  <Card title="Prompting Claude Opus 5" icon="lightbulb" href="https://platform.claude.com/docs/en/build-with-claude/prompt-engineering/prompting-claude-opus-5">
    Behavioral differences and prompting patterns specific to Claude Opus 5.
  </Card>
</CardGroup>

## Reference

<CardGroup cols={3}>
  <Card title="System prompt" icon="text" href="https://platform.claude.com/docs/en/release-notes/system-prompts/overview#claude-opus-5">
    The system prompt Claude Opus 5 uses on claude.ai and the Claude apps.
  </Card>

  <Card title="System card" icon="file" href="https://www.anthropic.com/claude-opus-5-system-card">
    Safety evaluations and deployment decisions for Claude Opus 5.
  </Card>

  <Card title="Pricing" icon="coins" href="https://platform.claude.com/docs/en/about-claude/pricing">
    Full price list, including batch discounts and prompt caching rates.
  </Card>

  <Card title="Model IDs and versioning" icon="fingerprint" href="https://platform.claude.com/docs/en/about-claude/models/model-ids-and-versions">
    How model IDs, aliases, and pinned snapshots work.
  </Card>

  <Card title="Model deprecations" icon="clock" href="https://platform.claude.com/docs/en/about-claude/model-deprecations">
    Lifecycle status and retirement commitments for every Claude model.
  </Card>
</CardGroup>